Welcome to Claude Academy
Learn to use AI safely, effectively, and with intention. Free courses, tutorials, and use cases from Anthropic’s education team.
Go deeper with Claude
Claude
Your thinking partner for big ambitions: work through a problem, pressure-test a draft, or make sense of a dataset in conversation.
Claude Cowork
Hand off work you can steer anywhere. Brief Claude on a task, step away, and come back to results you can trust.
Claude Code
Build software with Claude. Plan, write, debug, and ship wherever you code.
Claude Tag
For work that belongs to the team. Tag Claude in Slack, delegate in the open, and keep everyone in the loop.
Claude Platform
Build Claude into your products. Go from first call to production with the API, Claude Console, and MCP.
Develop AI Fluency
More about how AI worksMindsets and mental models that hold up as models and features change
AI Fluency: Framework and foundations
Learn to collaborate with AI effectively, efficiently, ethically, and safely using the 4D framework: Delegation, Description, Discernment, and Diligence.
AI capabilities and limitations
Build an accurate mental model of what large language models can and cannot do: next-token prediction, knowledge, working memory, steerability, and context limits.
Building effective human-agent teams (beta)
Explore the benefits of moving from single-player to multiplayer AI and learn how to prepare your team for the shift.