Question what’s next
Your thinking partner for big ambitions
*Usage limits apply. How fast you reach a limit depends on the model you use, how long your chats are, and how large your files are.
‡No 5-hour limit for verified accounts.
Prices shown don’t include applicable tax. Price and plans are subject to change at Anthropic's discretion.
Claude is an artificial intelligence, trained by Anthropic using Constitutional AI to be safe, accurate, and secure — the trusted assistant for you to do your best work.
You can use Claude for your own personal use or create a Team account to collaborate with your teammates. Learn more about Claude.
If you can dream it, Claude can help you do it. Claude can process large amounts of information, brainstorm ideas, generate text and code, help you understand subjects, coach you through difficult situations, simplify your busywork so you can focus on what matters most, and so much more.
Claude has six pricing plans available — Free, Pro, Max, Ultra, Team, and Enterprise. The Free plan offers limited use with no payment required. Learn more about available pricing plans.